# SDKs
Source: https://modelcontextprotocol.io/docs/2026-07-28/sdk

Official SDKs for building with Model Context Protocol

Build MCP servers and clients using our official SDKs. SDKs are classified into tiers based on feature completeness, protocol support, and maintenance commitment. Learn more about [SDK tiers](/community/sdk-tiers).

## Available SDKs

| SDK | Repository | Tier |
| :- | :- | -: |
|    [TypeScript](https://ts.sdk.modelcontextprotocol.io) | [modelcontextprotocol/typescript-sdk](https://github.com/modelcontextprotocol/typescript-sdk) | Tier 1 |
|    [Python](https://py.sdk.modelcontextprotocol.io) | [modelcontextprotocol/python-sdk](https://github.com/modelcontextprotocol/python-sdk) | Tier 1 |
|    [C#](https://csharp.sdk.modelcontextprotocol.io) | [modelcontextprotocol/csharp-sdk](https://github.com/modelcontextprotocol/csharp-sdk) | Tier 1 |
|    [Go](https://go.sdk.modelcontextprotocol.io) | [modelcontextprotocol/go-sdk](https://github.com/modelcontextprotocol/go-sdk) | Tier 1 |
|    [Rust](https://rust.sdk.modelcontextprotocol.io) | [modelcontextprotocol/rust-sdk](https://github.com/modelcontextprotocol/rust-sdk) | Tier 1 |
|    [Ruby](https://ruby.sdk.modelcontextprotocol.io) | [modelcontextprotocol/ruby-sdk](https://github.com/modelcontextprotocol/ruby-sdk) | Tier 1 |
|    Swift | [modelcontextprotocol/swift-sdk](https://github.com/modelcontextprotocol/swift-sdk) | Tier 1 |
|    [Java](https://java.sdk.modelcontextprotocol.io) | [modelcontextprotocol/java-sdk](https://github.com/modelcontextprotocol/java-sdk) | Tier 2 |
|    [PHP](https://php.sdk.modelcontextprotocol.io) | [modelcontextprotocol/php-sdk](https://github.com/modelcontextprotocol/php-sdk) | Tier 3 |
|    [Kotlin](https://kotlin.sdk.modelcontextprotocol.io) | [modelcontextprotocol/kotlin-sdk](https://github.com/modelcontextprotocol/kotlin-sdk) | Tier 3 |

See [SDK Tiering System](/community/sdk-tiers) for details on what each tier means.

## Getting Started

Each SDK follows the idioms and best practices of its language. SDKs adopt new protocol revisions on their own schedules, so check each SDK's documentation for the revisions it supports. All SDKs support:

* Creating MCP servers that expose tools, resources, and prompts
* Building MCP clients that can connect to any MCP server
* Local and remote transport protocols
* Protocol compliance with type safety

Visit the SDK page for your chosen language to find installation instructions, documentation, and examples.

## Next Steps

Ready to start building with MCP? Choose your path:

> [card] [Build a Server](/docs/2026-07-28/develop/build-server)
>
> Learn how to create your first MCP server

> [card] [Build a Client](/docs/2026-07-28/develop/build-client)
>
> Create applications that connect to MCP servers